# Changelog

All notable changes to this project will be documented in this file.

The format is based on [Keep a Changelog](https://keepachangelog.com/en/1.0.0/),
and this project adheres to [Semantic Versioning](https://semver.org/spec/v2.0.0.html).

## [Unreleased]

### 🔧 Chores
- Initial project setup and configuration

## [1.0.0] - 2025-08-01

### ✨ Features
- Initial release of Email IMAP Search Script
- TypeScript implementation with EmailSearcher class
- Support for IMAP email searching with various criteria
- Comprehensive test suite with Jest
- Email search examples and documentation

### 📚 Documentation
- Complete README with setup and usage instructions
- Environment configuration examples
- API documentation for EmailSearcher class

### 🧪 Tests
- Unit tests for EmailSearcher functionality
- Test coverage reporting
- Continuous integration setup

### 📦 Build System
- TypeScript configuration
- Jest testing framework setup
- npm package configuration

### 👥 Contributors
- Initial development team