- the subagents are in @agent/.claude/agents
- always use bun in this project